---
title: Claude Models on Google Cloud
url: https://platform.claude.com/docs/en/build-with-claude/claude-models-on-google-cloud/overview
description: Compare Claude Models on Google Cloud (Anthropic managed) and Claude Models on Google Cloud (Google managed), and find out which one you use.
---

You can use Claude through your Google Cloud project in two ways:

* **[Claude Models on Google Cloud (Anthropic managed)](https://platform.claude.com/docs/en/build-with-claude/claude-models-on-google-cloud/anthropic-managed):** Anthropic operates the [Claude API](https://platform.claude.com/docs/en/api/overview).
* **[Claude Models on Google Cloud (Google managed)](https://platform.claude.com/docs/en/build-with-claude/claude-models-on-google-cloud/google-managed):** Google operates Claude models as part of Google Cloud’s Agent Platform.

## How the two Google Cloud offerings differ

The following table compares Claude Models on Google Cloud (Anthropic managed) with Claude Models on Google Cloud (Google managed).

| Aspect | [Claude Models on Google Cloud (Anthropic managed)](https://platform.claude.com/docs/en/build-with-claude/claude-models-on-google-cloud/anthropic-managed) | [Claude Models on Google Cloud (Google managed)](https://platform.claude.com/docs/en/build-with-claude/claude-models-on-google-cloud/google-managed) |
| ----- | ----- | ----- |
| **API surface** | Claude API endpoints<br />`/v1/{endpoint}` | Agent Platform prediction endpoints |
| **Request format** | Same as the Claude API<br />`model` in the request body<br />`anthropic-version` header | `model` in the URL<br />`anthropic_version` in the request body |
| **Streaming** | `"stream": true` in the request body | A separate `:streamRawPredict` endpoint |
| **Location** | `global`<br />See [Project, location, and workspace resolution](https://platform.claude.com/docs/en/build-with-claude/claude-models-on-google-cloud/anthropic-managed#project-location-and-workspace-resolution). | A global, multi-region, or regional endpoint<br />See [Global, multi-region, and regional endpoints](https://platform.claude.com/docs/en/build-with-claude/claude-models-on-google-cloud/google-managed#global-multi-region-and-regional-endpoints). |
| **Model IDs for models earlier than Claude 4.6** | The Claude API ID<br />Example: `claude-haiku-4-5-20251001` | The Claude API ID, with `@` in place of the hyphen before the snapshot date<br />Example: `claude-haiku-4-5@20251001`<br />See [Model IDs and versioning](https://platform.claude.com/docs/en/about-claude/models/model-ids-and-versions). |
| **Services to enable on your project** | See [Set up your account](https://platform.claude.com/docs/en/build-with-claude/claude-models-on-google-cloud/anthropic-managed#set-up-your-account). | The Agent Platform API<br />`aiplatform.googleapis.com` |
| **Anthropic organization** | A new Anthropic organization for your project | None |
| **Billing** | Google Cloud Marketplace | Google Cloud, as Agent Platform usage |
| **Rate limits** | Managed by Anthropic | Managed by Google Cloud |

## Feature support

Each offering’s page has a section on feature support:

* [Feature support for Claude Models on Google Cloud (Anthropic managed)](https://platform.claude.com/docs/en/build-with-claude/claude-models-on-google-cloud/anthropic-managed#feature-support)
* [Feature support for Claude Models on Google Cloud (Google managed)](https://platform.claude.com/docs/en/build-with-claude/claude-models-on-google-cloud/google-managed#feature-support)

To check one feature, find its page in the [Features overview](https://platform.claude.com/docs/en/build-with-claude/overview) and see the **Availability** section. That section names each offering that supports the feature.

## What both offerings share

* **Credentials:** Both offerings use Google Cloud credentials, including Application Default Credentials. You grant access to each offering separately, through its own IAM roles.

  * [Credentials for Claude Models on Google Cloud (Anthropic managed)](https://platform.claude.com/docs/en/build-with-claude/claude-models-on-google-cloud/anthropic-managed#authentication)
  * [Credentials for Claude Models on Google Cloud (Google managed)](https://platform.claude.com/docs/en/build-with-claude/claude-models-on-google-cloud/google-managed#before-making-api-calls)

* **Billing:** Charges for both offerings appear on your Google Cloud bill.

  * [Billing for Claude Models on Google Cloud (Anthropic managed)](https://platform.claude.com/docs/en/build-with-claude/claude-models-on-google-cloud/anthropic-managed#billing)
  * [Billing for Claude Models on Google Cloud (Google managed)](https://platform.claude.com/docs/en/build-with-claude/claude-models-on-google-cloud/google-managed#billing)

* **Model IDs:** Claude 4.6 and later models use their Claude API IDs on both offerings. See [Model IDs and versioning](https://platform.claude.com/docs/en/about-claude/models/model-ids-and-versions).

* **SDKs:** Both offerings use the Anthropic SDK for your language. [Which offering are you using?](https://platform.claude.com/docs/en/build-with-claude/claude-models-on-google-cloud/overview#which-offering-are-you-using) names the client that each offering uses. To install the SDK, see each offering’s own section.

  * [SDK for Claude Models on Google Cloud (Anthropic managed)](https://platform.claude.com/docs/en/build-with-claude/claude-models-on-google-cloud/anthropic-managed#install-an-sdk)
  * [SDK for Claude Models on Google Cloud (Google managed)](https://platform.claude.com/docs/en/build-with-claude/claude-models-on-google-cloud/google-managed#install-an-sdk-for-accessing-vertex-ai)

## Moving between the two offerings

Follow the steps for whichever offering you’re moving to:

* [Steps for moving to Claude Models on Google Cloud (Anthropic managed)](https://platform.claude.com/docs/en/build-with-claude/claude-models-on-google-cloud/anthropic-managed#migrating-from-google-managed)
* [Steps for moving to Claude Models on Google Cloud (Google managed)](https://platform.claude.com/docs/en/build-with-claude/claude-models-on-google-cloud/google-managed#migrating-from-anthropic-managed)

## Which offering are you using?

The following table lists values that identify Claude Models on Google Cloud (Anthropic managed) and Claude Models on Google Cloud (Google managed). Find a value you already have. For example, look for the host in your request URLs or the SDK client in your code. The heading of that value’s column is your offering.

| What to check | [Claude Models on Google Cloud (Anthropic managed)](https://platform.claude.com/docs/en/build-with-claude/claude-models-on-google-cloud/anthropic-managed) | [Claude Models on Google Cloud (Google managed)](https://platform.claude.com/docs/en/build-with-claude/claude-models-on-google-cloud/google-managed) |
| ----- | ----- | ----- |
| **Where your requests go** | `claude.googleapis.com`<br />The URL includes your workspace ID.<br />It ends in a Claude API path, such as `.../invoke/v1/messages`. | One of these Agent Platform hosts:<br />`aiplatform.googleapis.com`<br />`aiplatform.us.rep.googleapis.com`<br />`aiplatform.eu.rep.googleapis.com`<br />`{region}-aiplatform.googleapis.com`<br />The URL path contains `.../publishers/anthropic/models/{model}`.<br />It ends in `:rawPredict` or `:streamRawPredict`. |
| **SDK client in your code** | `AnthropicGoogleCloud` (csharp: `AnthropicGoogleCloudClient`; go: `googlecloud.NewClient()`; java: `GoogleCloudBackend`; php: `Anthropic\GoogleCloud\Client`; ruby: `Anthropic::GoogleCloudClient`)<br />In every SDK, the client name contains `GoogleCloud` (all lowercase in Go). | `AnthropicVertex` (csharp: `AnthropicVertexClient`; go: `vertex.WithGoogleAuth()`; java: `VertexBackend`; php: `Anthropic\Vertex\Client`; ruby: `Anthropic::VertexClient`)<br />In every SDK, the client name contains `Vertex` (all lowercase in Go). |
| **IAM roles that grant access** | `roles/claude.admin`<br />`roles/claude.user`<br />`roles/claude.viewer` | Agent Platform IAM roles |
| **Management console** | The Claude Console, at `platform.claude.com`<br />You open it from the Google Cloud console. | The Google Cloud console |
| **Where each offering appears in the Google Cloud console** | The option labeled **Anthropic managed**<br />See [Set up your account](https://platform.claude.com/docs/en/build-with-claude/claude-models-on-google-cloud/anthropic-managed#set-up-your-account). | Claude models in [Model Garden](https://cloud.google.com/model-garden) |

If you call `api.anthropic.com` with an API key, you use neither offering. To move those calls to Claude Models on Google Cloud (Anthropic managed), see [Moving from an existing Anthropic organization](https://platform.claude.com/docs/en/build-with-claude/claude-models-on-google-cloud/anthropic-managed#moving-from-an-existing-anthropic-organization).

## Next steps

<CardGroup cols={2}>
  <Card title="Claude Models on Google Cloud (Anthropic managed)" icon="cloud" href="https://platform.claude.com/docs/en/build-with-claude/claude-models-on-google-cloud/anthropic-managed">
    Set up your account and make your first request.
  </Card>

  <Card title="Claude Models on Google Cloud (Google managed)" icon="cloud" href="https://platform.claude.com/docs/en/build-with-claude/claude-models-on-google-cloud/google-managed">
    Install an SDK and make your first request.
  </Card>

  <Card title="IAM permissions for Claude Models on Google Cloud (Anthropic managed)" icon="lock" href="https://platform.claude.com/docs/en/api/claude-models-on-google-cloud-anthropic-managed-iam-permissions">
    Look up permissions, roles, and audit log types.
  </Card>
</CardGroup>