---
title: Claude Models on Google Cloud (Anthropic managed)
url: https://platform.claude.com/docs/en/build-with-claude/claude-models-on-google-cloud/anthropic-managed
description: Claude Models on Google Cloud (Anthropic managed) is the Claude API, run by Anthropic and reached through your Google Cloud project.
---

Google Cloud handles access and billing for Claude Models on Google Cloud (Anthropic managed). To compare the two Google Cloud offerings, or to check which one you use, see [Claude Models on Google Cloud](https://platform.claude.com/docs/en/build-with-claude/claude-models-on-google-cloud/overview).

## Set up your account

To set up your account for Claude Models on Google Cloud (Anthropic managed), you need the following:

* Permission to purchase in Google Cloud Marketplace on your billing account
* Permission to enable services on the project
* An [IAM role that lets you open the Claude Console](https://platform.claude.com/docs/en/build-with-claude/claude-models-on-google-cloud/anthropic-managed#using-the-claude-console), which you need for step 4

These steps create a new Anthropic organization for your Google Cloud project. It’s separate from any Anthropic organization your company already has. That includes a Claude Enterprise organization. To move from an existing organization, see [Moving from an existing Anthropic organization](https://platform.claude.com/docs/en/build-with-claude/claude-models-on-google-cloud/anthropic-managed#moving-from-an-existing-anthropic-organization).

If you have an existing discount, contact your Anthropic or Google Cloud account representative before you start these steps. Discounts can’t be applied to past usage.

<Steps>
  <Step title="Subscribe in Marketplace">
    1. Open [Google Cloud Marketplace](https://console.cloud.google.com/marketplace) and find the **Claude Models on Google Cloud (Anthropic managed)** listing.
    2. Click **Subscribe** and complete the purchase flow.
    3. Return to the listing and click **Manage on Console**. This opens the Claude page in the Google Cloud console.

    To return later, open the [Claude page in the Google Cloud console](https://console.cloud.google.com/agent-platform/claude-platform). Select your project. Then, select **Anthropic managed**.
  </Step>

  <Step title="Enable the services">
    Enable two services on every project that calls Claude Models on Google Cloud (Anthropic managed):

    * `claude.googleapis.com` serves the API for Claude Models on Google Cloud (Anthropic managed). This service also defines the IAM permissions. Calls fail without it.
    * `anthropic-managed-claude.cloudpartnerservices.goog` is the Marketplace service that attributes the project’s usage to your subscription.

    ```bash CLI
    gcloud services enable claude.googleapis.com \
      anthropic-managed-claude.cloudpartnerservices.goog \
      --project=my-project-id
    ```

    Replace `my-project-id` with your project ID.

    You can also enable both from the Claude page or from **APIs & Services**. Enabling is a one-time step for each project. To check that both services are enabled, run `gcloud services list --enabled --project=my-project-id` and look for both names.
  </Step>

  <Step title="Set up your Anthropic organization">
    1. On the Claude page, click **Activate**.
    2. In the Anthropic setup flow, enter a contact email address.
    3. Open the setup link sent to that address.
    4. Fill in the organization’s name, entity type, country, and intended use.
    5. Accept Anthropic’s Commercial Terms of Service and Usage Policy.

    Anthropic uses the contact address for setup and service notices. If you [enable HIPAA readiness](https://platform.claude.com/docs/en/build-with-claude/claude-models-on-google-cloud/anthropic-managed#hipaa-readiness), Anthropic also records this address with your acceptance of the Business Associate Agreement (BAA). For how people open the Claude Console after setup, see [Using the Claude Console](https://platform.claude.com/docs/en/build-with-claude/claude-models-on-google-cloud/anthropic-managed#using-the-claude-console).
  </Step>

  <Step title="Open the Claude Console">
    When your Anthropic organization is active, the button on the Claude page changes to **Open Claude Console**. Click it. Google Cloud checks your IAM access. Then it redirects your browser to `platform.claude.com`. You’re signed in to the new organization.

    If Google asks you to allow the Claude Console, see [Allow the Claude Console in Google Workspace](https://platform.claude.com/docs/en/build-with-claude/claude-models-on-google-cloud/anthropic-managed#allow-the-claude-console-in-google-workspace).

    While you’re in the Claude Console, [find your workspace ID](https://platform.claude.com/docs/en/build-with-claude/claude-models-on-google-cloud/anthropic-managed#find-your-workspace-id) and copy it. Everyone who calls Claude Models on Google Cloud (Anthropic managed) needs it. Pass it on to your developers.
  </Step>
</Steps>

To add another project, repeat these steps in that project, starting from step 2.

### Troubleshooting account setup

If you run into one of the following problems while you set up Claude Models on Google Cloud (Anthropic managed), apply its fix:

* **`gcloud services enable` can’t find `anthropic-managed-claude.cloudpartnerservices.goog`:** Run the command as the account that completed the Marketplace purchase, or contact your Anthropic account representative.
* **A permission error on your first API call:** Check that `claude.googleapis.com` is enabled on the project you’re calling. Check that the caller has `roles/claude.user` or `roles/claude.admin` on that project. For what each role allows, see [IAM roles](https://platform.claude.com/docs/en/build-with-claude/claude-models-on-google-cloud/anthropic-managed#iam-roles). A new grant or a newly enabled service can take a moment to apply.
* **“Signed in as a different account” after following the setup link:** Click **Log out and continue**. Then use the email address you entered in step 3.
* **The button says “Finish Setup” instead of “Open Claude Console”:** Your Anthropic organization exists, but its setup isn’t complete. An administrator has to finish the organization details form.
* **“Access blocked” on a Google page:** Ask your Google Workspace or Cloud Identity administrator to follow the steps in [Allow the Claude Console in Google Workspace](https://platform.claude.com/docs/en/build-with-claude/claude-models-on-google-cloud/anthropic-managed#allow-the-claude-console-in-google-workspace).
* **The Usage page shows no data after your first API call:** Usage data can take a few minutes to appear in the Claude Console.

## Manage access

### IAM roles

Claude Models on Google Cloud (Anthropic managed) has three predefined IAM roles. Grant roles on the project.

| Role | Display name | What it allows |
| ----- | ----- | ----- |
| `roles/claude.viewer` | Claude Viewer | Every `get` and `list` permission on workspace resources<br />This role is read-only. |
| `roles/claude.user` | Claude User | Everything `roles/claude.viewer` allows, plus creating and changing workspace resources<br />This includes sending messages and counting tokens. It also includes managing batches, files, skills, and Claude Managed Agents resources. |
| `roles/claude.admin` | Claude Admin | Everything `roles/claude.user` allows, plus the permissions checked on your Anthropic organization<br />Organization-level routes act on your Anthropic organization as a whole, not on one workspace. |

For example, the following command lets a service account call Claude Models on Google Cloud (Anthropic managed):

```bash CLI
gcloud projects add-iam-policy-binding my-project-id \
  --member="serviceAccount:my-app@my-project-id.iam.gserviceaccount.com" \
  --role="roles/claude.user"
```

For permissions, predefined roles, and audit log types, see [IAM permissions for Claude Models on Google Cloud (Anthropic managed)](https://platform.claude.com/docs/en/api/claude-models-on-google-cloud-anthropic-managed-iam-permissions).

Enabling `claude.googleapis.com` creates a service agent for the project. Don’t remove its role grants. Removing them stops Claude Models on Google Cloud (Anthropic managed) from working in the project.

### Using the Claude Console

With Claude Models on Google Cloud (Anthropic managed), you can’t use an email address to sign in to your Anthropic organization. Instead, click **Open Claude Console** on the [Claude page](https://platform.claude.com/docs/en/build-with-claude/claude-models-on-google-cloud/anthropic-managed#set-up-your-account) in the Google Cloud console. Google Cloud IAM controls who can open the Claude Console. Of the three predefined [IAM roles](https://platform.claude.com/docs/en/build-with-claude/claude-models-on-google-cloud/anthropic-managed#iam-roles), only `roles/claude.admin` on the project lets you open the Claude Console.

#### Allow the Claude Console in Google Workspace

When you open the Claude Console, Google might show a consent screen that asks you to allow it. Select the Google account you use in the Google Cloud console. If Google shows a checkbox labeled **See, create, edit, and delete your Anthropic-managed Claude Platform resources**, select it, then click **Continue**. If you don’t select it, the Claude Console can’t connect and asks you to try again.

The consent screen applies only to the Claude Console, not to API and SDK calls from your own code. If you sign in with Workforce Identity Federation, you don’t get this consent screen.

Google treats the Claude Console as a third-party app. Your Google Workspace or Cloud Identity administrator controls the **Unconfigured third-party apps** setting at **Security > Access and data control > API controls > Settings** in the Google Admin console. If that setting is anything other than **Allow users to access any third-party apps**, Google can block people instead of showing the consent screen. Blocked people can’t use the Claude Console until the administrator allows it. An administrator who restricts Google services might also need to allow it.

To allow the Claude Console, an administrator with the **Service Settings** privilege follows these steps in the Google Admin console:

1. Go to **Security > Access and data control > API controls**.

2. Click **Manage App Access**.

3. Under **Configured apps**, click **Configure new app**.

4. Enter the following client ID, then click **Search**:

   ```text wrap
   713353885684-ipfv4m15r2hpjl35kb76napu1lghk3mc.apps.googleusercontent.com
   ```

5. Click the app in the search results.

6. For **Scope**, choose one of the following, then click **Continue**:

   * To cover the people with `roles/claude.admin`, click **Select org units**, click **Include organizations**, select the checkbox for each organizational unit they’re in, then click **Select**.
   * To cover everyone, leave the top organizational unit selected.

7. For **Access to Google data**, choose one of the following, then click **Continue**:

   * **Specific Google data:** The app can request only the scopes you specify. Specify all of these scopes:

     * `openid`
     * `email` (also written `https://www.googleapis.com/auth/userinfo.email`)
     * `https://www.googleapis.com/auth/claude.api`

   * **Limited:** The app can access only unrestricted Google services. Choose this if your organization doesn’t restrict any Google services.

   * **Trusted:** The app can access all Google services, both restricted and unrestricted. Choose this only if you can’t use either of the preceding options. The Claude Console requests only the scopes listed earlier, but **Trusted** doesn’t limit it to them.

8. Review the settings, then click **Finish**.

If the app is already listed under **Configured apps**, replace steps 3–5: point to it and click **Change access**. If someone requested access to it, replace steps 2–5: click **Apps pending review**, point to the app, and click **Configure access**. Then, make the same choices as in steps 6 and 7.

Changes can take up to 24 hours to take effect. For more about these settings, see [Control which apps access Google Workspace data](https://knowledge.workspace.google.com/admin/apps/control-which-apps-access-google-workspace-data) in Google’s documentation.

Google shows a blocked person an “Access blocked” page with an error code such as `access_not_configured` or `admin_policy_enforced`. The page can show a message from the administrator or offer a way to request access. To remove the block, the administrator follows the steps in this section.

### Workspaces

In Claude Models on Google Cloud (Anthropic managed), setup creates your Anthropic organization with one workspace, the Default Workspace. To create more workspaces, [open the Claude Console](https://platform.claude.com/docs/en/build-with-claude/claude-models-on-google-cloud/anthropic-managed#using-the-claude-console) and go to **Settings > Workspaces**. On the same page, you can rename or archive any workspace except the Default Workspace. Each workspace has its own [workspace ID](https://platform.claude.com/docs/en/build-with-claude/claude-models-on-google-cloud/anthropic-managed#find-your-workspace-id). Files, skills, batches, Claude Managed Agents sessions, and other workspace resources belong to the workspace whose ID you [set for the request](https://platform.claude.com/docs/en/build-with-claude/claude-models-on-google-cloud/anthropic-managed#project-location-and-workspace-resolution).

You grant [IAM roles](https://platform.claude.com/docs/en/build-with-claude/claude-models-on-google-cloud/anthropic-managed#iam-roles) on the project, so a role applies to every workspace in that project. When teams need separate access, give each team its own Google Cloud project. Each project has its own Anthropic organization, so repeat the [setup steps](https://platform.claude.com/docs/en/build-with-claude/claude-models-on-google-cloud/anthropic-managed#set-up-your-account) in each project, starting from step 2.

## Before making API calls

To call Claude Models on Google Cloud (Anthropic managed), you need the following:

1. A Google Cloud project with an active subscription and an Anthropic organization whose setup is complete. See [Set up your account](https://platform.claude.com/docs/en/build-with-claude/claude-models-on-google-cloud/anthropic-managed#set-up-your-account).
2. The [gcloud CLI](https://cloud.google.com/sdk/docs/install) installed, for local development.
3. The `roles/claude.user` role, granted on the project to the identity that makes the calls.
4. Application Default Credentials for that identity. See [Authentication](https://platform.claude.com/docs/en/build-with-claude/claude-models-on-google-cloud/anthropic-managed#authentication).
5. Your project ID and your [workspace ID](https://platform.claude.com/docs/en/build-with-claude/claude-models-on-google-cloud/anthropic-managed#find-your-workspace-id).

To grant the role to your own account for local development, run the following command. You need permission to change the project’s IAM policy.

```bash CLI
gcloud projects add-iam-policy-binding my-project-id \
  --member="user:you@example.com" \
  --role="roles/claude.user"
```

Replace `my-project-id` with your project ID. Replace `you@example.com` with your Google account’s email address. To see the project gcloud is using, run `gcloud config get-value project`. For service accounts and the other roles, see [IAM roles](https://platform.claude.com/docs/en/build-with-claude/claude-models-on-google-cloud/anthropic-managed#iam-roles).

### Find your workspace ID

To find your workspace ID for Claude Models on Google Cloud (Anthropic managed), [open the Claude Console](https://platform.claude.com/docs/en/build-with-claude/claude-models-on-google-cloud/anthropic-managed#using-the-claude-console) and go to **Settings > Workspaces**. The ID starts with `wrkspc_`. If you can’t open the Claude Console, ask someone who can open it to send you the ID.

Set the project and workspace as environment variables so that the SDK client and the [`ant` CLI](https://platform.claude.com/docs/en/cli-sdks-libraries/cli/quickstart) pick them up:

```bash CLI
export ANTHROPIC_GOOGLE_CLOUD_PROJECT="my-project-id"
export ANTHROPIC_GOOGLE_CLOUD_WORKSPACE_ID="wrkspc_01AbCdEf23GhIj"
```

### Install an SDK

The [SDK client](https://platform.claude.com/docs/en/cli-sdks-libraries/overview) for Claude Models on Google Cloud (Anthropic managed) is `AnthropicGoogleCloud` (csharp: `AnthropicGoogleCloudClient`; go: `googlecloud.NewClient()`; java: `GoogleCloudBackend`; php: `Anthropic\GoogleCloud\Client`; ruby: `Anthropic::GoogleCloudClient`; rust: `google_cloud::Client`). The client resolves your Google credentials. It also builds the base URL from your project, location, and workspace ID.

<Note>
  The SDK client for Claude Models on Google Cloud (Anthropic managed) is in beta.
</Note>

Install the package that provides the client:

<Tabs>
  <Tab title="Python">
    ```bash
    pip install -U "anthropic[google_cloud]"
    ```
  </Tab>

  <Tab title="TypeScript">
    ```bash
    npm install @anthropic-ai/google-cloud-sdk
    ```
  </Tab>

  <Tab title="C#">
    ```bash
    dotnet add package Anthropic.GoogleCloud
    ```
  </Tab>

  <Tab title="Go">
    ```bash
    go get github.com/anthropics/anthropic-sdk-go/v2/googlecloud
    ```
  </Tab>

  <Tab title="Java">
    <Tabs>
      <Tab title="Gradle">
        ```kotlin
        implementation("com.anthropic:anthropic-java:3.27.0")
        implementation("com.anthropic:anthropic-java-google-cloud:3.27.0")
        ```
      </Tab>

      <Tab title="Maven">
        ```xml
        <dependency>
            <groupId>com.anthropic</groupId>
            <artifactId>anthropic-java</artifactId>
            <version>3.27.0</version>
        </dependency>
        <dependency>
            <groupId>com.anthropic</groupId>
            <artifactId>anthropic-java-google-cloud</artifactId>
            <version>3.27.0</version>
        </dependency>
        ```
      </Tab>
    </Tabs>
  </Tab>

  <Tab title="PHP">
    ```bash
    composer require anthropic-ai/sdk google/auth
    ```
  </Tab>

  <Tab title="Ruby">
    ```bash
    gem install anthropic googleauth
    ```
  </Tab>

  <Tab title="Rust">
    ```bash
    cargo add anthropic --features google-cloud
    cargo add tokio --features macros,rt-multi-thread
    ```
  </Tab>
</Tabs>

To use the `ant` CLI instead, [install or update the CLI](https://platform.claude.com/docs/en/cli-sdks-libraries/cli/quickstart#installation) to the latest version. A version without support for Claude Models on Google Cloud (Anthropic managed) ignores the `ANTHROPIC_GOOGLE_CLOUD_*` variables. It then does one of the following:

* Sends the request to the Claude API with any other credential you’ve set up
* Fails with an authentication error

## Making requests

Claude Models on Google Cloud (Anthropic managed) serves Claude API endpoints under a base URL that names your project, a location, and your workspace:

```text wrap
https://claude.googleapis.com/v1/projects/{project}/locations/global/workspaces/{workspace}/invoke
```

The [organization-level routes](https://platform.claude.com/docs/en/build-with-claude/claude-models-on-google-cloud/anthropic-managed#iam-roles) under `/v1/organizations/`, the [user profile](https://platform.claude.com/docs/en/manage-claude/user-profiles) routes under `/v1/user_profiles`, and the routes under `/v1/compliance/` use a base URL without the workspace:

```text wrap
https://claude.googleapis.com/v1/projects/{project}/locations/global/claudeOrganization/invoke
```

If you don’t [set the base URL](https://platform.claude.com/docs/en/build-with-claude/claude-models-on-google-cloud/anthropic-managed#project-location-and-workspace-resolution), the latest version of the SDK client chooses between these two for each request.

Append the Claude API path to the base URL. For example, the [Messages API](https://platform.claude.com/docs/en/api/messages/create) is at `.../invoke/v1/messages`. Three things differ from a Claude API request:

* **Base URL:** The project-scoped URLs shown earlier, in place of `https://api.anthropic.com`.
* **Authentication:** An `Authorization: Bearer` header with a Google access token. Don’t send an `x-api-key` header.
* **Workspace:** The workspace ID is part of the URL. Don’t send an `anthropic-workspace-id` header.

Everything else is the same as on the Claude API, including the following:

* The `anthropic-version` and `anthropic-beta` headers
* The request body
* Streaming
* The response

One exception is request size: Messages and Token Counting requests have a lower limit. For that limit, see the API overview’s [Request size limits](https://platform.claude.com/docs/en/api/overview#request-size-limits) section.

Code samples elsewhere in this documentation create the Claude API client and read an API key. To run one with Claude Models on Google Cloud (Anthropic managed), replace its import and client constructor with the ones in the following examples. For a cURL sample, apply the three differences listed earlier.

Before running these examples, complete the steps in [Before making API calls](https://platform.claude.com/docs/en/build-with-claude/claude-models-on-google-cloud/anthropic-managed#before-making-api-calls). If you have a zero data retention (ZDR) arrangement, [check that it applies to Claude Opus 5.6](https://platform.claude.com/docs/en/build-with-claude/claude-models-on-google-cloud/anthropic-managed#data-retention) before you call that model.

<CodeGroup>
  ```bash cURL
  curl "https://claude.googleapis.com/v1/projects/$ANTHROPIC_GOOGLE_CLOUD_PROJECT/locations/global/workspaces/$ANTHROPIC_GOOGLE_CLOUD_WORKSPACE_ID/invoke/v1/messages" \
    -H "Authorization: Bearer $(gcloud auth application-default print-access-token)" \
    -H "content-type: application/json" \
    -H "anthropic-version: 2026-10-21" \
    -d '{
      "model": "claude-opus-5-6",
      "max_tokens": 1024,
      "messages": [
        {"role": "user", "content": "Hello, Claude"}
      ]
    }'
  ```

  ```bash CLI
  ant messages create \
    --model claude-opus-5-6 \
    --max-tokens 1024 \
    --message '{role: user, content: "Hello, Claude"}'
  ```

  ```python Python
  from anthropic import AnthropicGoogleCloud

  client = AnthropicGoogleCloud()

  message = client.messages.create(
      model="claude-opus-5-6",
      max_tokens=1024,
      messages=[{"role": "user", "content": "Hello, Claude"}],
  )
  print(message)
  ```

  ```typescript TypeScript
  import { AnthropicGoogleCloud } from "@anthropic-ai/google-cloud-sdk";

  const client = new AnthropicGoogleCloud();

  const message = await client.messages.create({
    model: "claude-opus-5-6",
    max_tokens: 1024,
    messages: [{ role: "user", content: "Hello, Claude" }]
  });
  console.log(message);
  ```

  ```csharp C#
  using Anthropic.GoogleCloud;
  using Anthropic.Models.Messages;

  var client = new AnthropicGoogleCloudClient();

  var parameters = new MessageCreateParams
  {
      Model = Model.ClaudeOpus5_6,
      MaxTokens = 1024,
      Messages = [new UserMessageParam { Content = "Hello, Claude" }]
  };

  var message = await client.Messages.Create(parameters);
  Console.WriteLine(message);
  ```

  ```go Go
  import (
  	"context"
  	"fmt"

  	"github.com/anthropics/anthropic-sdk-go/v2"
  	"github.com/anthropics/anthropic-sdk-go/v2/googlecloud"
  )

  func main() {
  	client, err := googlecloud.NewClient(context.Background(), googlecloud.ClientConfig{})
  	if err != nil {
  		panic(err)
  	}

  	message, err := client.Messages.New(context.Background(), anthropic.MessageNewParams{
  		Model:     anthropic.ModelClaudeOpus5_6,
  		MaxTokens: 1024,
  		Messages: []anthropic.MessageParam{
  			anthropic.NewUserMessage(anthropic.NewTextBlock("Hello, Claude")),
  		},
  	})
  	if err != nil {
  		panic(err)
  	}

  	fmt.Println(message)
  }
  ```

  ```java Java
  import com.anthropic.client.AnthropicClient;
  import com.anthropic.client.okhttp.AnthropicOkHttpClient;
  import com.anthropic.googlecloud.backends.GoogleCloudBackend;
  import com.anthropic.models.messages.Message;
  import com.anthropic.models.messages.MessageCreateParams;
  import com.anthropic.models.messages.Model;

  void main() {
      AnthropicClient client = AnthropicOkHttpClient.builder()
          .backend(GoogleCloudBackend.fromEnv())
          .build();

      Message message = client.messages().create(
          MessageCreateParams.builder()
              .model(Model.CLAUDE_OPUS_5_6)
              .maxTokens(1024)
              .addUserMessage("Hello, Claude")
              .build()
      );

      IO.println(message);
  }
  ```

  ```php PHP
  use Anthropic\GoogleCloud\Client;
  use Anthropic\Messages\Model;

  $client = new Client();

  $message = $client->messages->create(
      model: Model::CLAUDE_OPUS_5_6,
      maxTokens: 1024,
      messages: [['role' => 'user', 'content' => 'Hello, Claude']],
  );

  echo $message;
  ```

  ```ruby Ruby
  require "anthropic"

  client = Anthropic::GoogleCloudClient.new

  message = client.messages.create(
    model: Anthropic::Model::CLAUDE_OPUS_5_6,
    max_tokens: 1024,
    messages: [{ role: "user", content: "Hello, Claude" }]
  )

  puts message
  ```

  ```rust Rust
  use anthropic::{
      platforms::google_cloud,
      types::messages::{MessageCreateParams, MessageParam, Model},
  };

  let client = google_cloud::Client::from_env()?;

  let question = MessageParam::user("Hello, Claude");
  let params = MessageCreateParams::new(Model::ClaudeOpus5_6, [question], 1024);
  let message = client.messages().create(params).await?;
  println!("{message:#?}");
  ```
</CodeGroup>

To call the API over raw HTTP, send an access token from Application Default Credentials. On a machine with the gcloud CLI, `gcloud auth application-default print-access-token` prints one. Access tokens are short-lived, so generate a new one when you need it instead of storing it. For other credential sources, see [Authentication](https://platform.claude.com/docs/en/build-with-claude/claude-models-on-google-cloud/anthropic-managed#authentication).

### API model IDs

Claude Models on Google Cloud (Anthropic managed) uses the same model IDs as the Claude API. It offers the following models:

| Model | Model ID |
| :---- | :---- |
| Claude Fable 5.2 | `claude-fable-5-2` |
| Claude Mythos 5.2 ([limited availability](https://support.claude.com/articles/14604842)) | `claude-mythos-5-2` |
| Claude Fable 5.1 | `claude-fable-5-1` |
| Claude Mythos 5.1 ([limited availability](https://support.claude.com/articles/14604842)) | `claude-mythos-5-1` |
| Claude Fable 5 | `claude-fable-5` |
| Claude Mythos 5 ([limited availability](https://support.claude.com/articles/14604842)) | `claude-mythos-5` |
| Claude Opus 5.6 | `claude-opus-5-6` |
| Claude Opus 5.5 | `claude-opus-5-5` |
| Claude Opus 5 | `claude-opus-5` |
| Claude Opus 4.8 | `claude-opus-4-8` |
| Claude Opus 4.7 | `claude-opus-4-7` |
| Claude Opus 4.6 | `claude-opus-4-6` |
| Claude Opus 4.5 ([deprecated](https://platform.claude.com/docs/en/about-claude/model-deprecations)) | `claude-opus-4-5-20251101` |
| Claude Sonnet 5.6 | `claude-sonnet-5-6` |
| Claude Sonnet 5.5 | `claude-sonnet-5-5` |
| Claude Sonnet 5 | `claude-sonnet-5` |
| Claude Sonnet 4.6 | `claude-sonnet-4-6` |
| Claude Haiku 5.5 | `claude-haiku-5-5` |
| Claude Haiku 4.5 | `claude-haiku-4-5-20251001` |

Claude Models on Google Cloud (Anthropic managed) follows the Claude API’s lifecycle schedule. For the dates, see [Model deprecations](https://platform.claude.com/docs/en/about-claude/model-deprecations). To compare models, see [Models overview](https://platform.claude.com/docs/en/models/overview).

A request for a model that your Anthropic organization doesn’t have access to returns a [404 `not_found_error`](https://platform.claude.com/docs/en/api/errors#http-errors).

## Project, location, and workspace resolution

The client for Claude Models on Google Cloud (Anthropic managed) takes the settings in the following table. A value you pass when you create the client wins over the environment variable. To set the project and workspace ID explicitly, pass `project` (go: `Project`; java, rust: `.project()`; csharp: `GoogleCloudClientOptions.Project`; cli: `--google-cloud-project`) and `workspace_id` (typescript, php: `workspaceId`; go: `WorkspaceID`; java: `.workspaceId()`; csharp: `GoogleCloudClientOptions.WorkspaceId`; cli: `--google-cloud-workspace-id`; rust: `.workspace_id()`).

| Setting | Environment variable | If unset |
| ----- | ----- | ----- |
| Project ID | `ANTHROPIC_GOOGLE_CLOUD_PROJECT`, then `GOOGLE_CLOUD_PROJECT` | The project that Application Default Credentials reports, when the credential type carries one |
| Workspace ID | `ANTHROPIC_GOOGLE_CLOUD_WORKSPACE_ID` | The client raises an error unless you set the base URL. [Organization-level routes](https://platform.claude.com/docs/en/build-with-claude/claude-models-on-google-cloud/anthropic-managed#iam-roles), [user profile](https://platform.claude.com/docs/en/manage-claude/user-profiles) routes, and the routes under `/v1/compliance/` don’t need a workspace ID. |
| Location | `ANTHROPIC_GOOGLE_CLOUD_LOCATION` | `global` |
| Base URL | `ANTHROPIC_GOOGLE_CLOUD_BASE_URL` | Derived from the project, location, and workspace ID |

Leave the location at `global`. The location is separate from where inference runs, so for US-only inference, set `inference_geo: "us"` on each request, as described in [Data residency](https://platform.claude.com/docs/en/manage-claude/data-residency#inference-geo).

The `ant` CLI takes the same settings as flags:

* **Project ID:** `--google-cloud-project`
* **Workspace ID:** `--google-cloud-workspace-id`
* **Location:** `--google-cloud-location`
* **Base URL:** `--google-cloud-base-url`

The CLI uses Claude Models on Google Cloud (Anthropic managed) when the project, workspace ID, or location is set. Setting `GOOGLE_CLOUD_PROJECT`, the base URL, or both isn’t enough.

## Authentication

Each request to Claude Models on Google Cloud (Anthropic managed) carries a Google OAuth 2.0 access token in an `Authorization: Bearer` header. The token has the `https://www.googleapis.com/auth/cloud-platform` scope.

Google Cloud handles access. Its gateway at `claude.googleapis.com` does the following for each request:

1. Checks your Google Cloud credentials.
2. Checks that the caller holds the IAM permission that the request needs. If the caller doesn’t, Google Cloud returns an HTTP 403 error.
3. Forwards the request to Anthropic. Anthropic validates the request.

To grant permissions, see [IAM roles](https://platform.claude.com/docs/en/build-with-claude/claude-models-on-google-cloud/anthropic-managed#iam-roles).

The SDK client gets the token from [Application Default Credentials](https://cloud.google.com/docs/authentication/application-default-credentials) (ADC). Any credential source that ADC supports works:

* **Local development:** Run `gcloud auth application-default login`.
* **On Google Cloud:** The client automatically uses the service account attached to the workload, for example on Compute Engine, GKE, or Cloud Run.
* **A service account key file:** Set `GOOGLE_APPLICATION_CREDENTIALS` to its path.
* **Workload Identity Federation and service account impersonation:** Configure them as you would for any Google Cloud API.

Check that ADC is working:

```bash CLI
gcloud auth application-default print-access-token
```

Claude Models on Google Cloud (Anthropic managed) doesn’t use API keys. In the Claude Console, you can’t create API keys for the Anthropic organization that setup creates. The SDK client for Claude Models on Google Cloud (Anthropic managed) ignores these environment variables:

* `ANTHROPIC_API_KEY`
* `ANTHROPIC_AUTH_TOKEN`
* `ANTHROPIC_BASE_URL`

### Credential precedence

The SDK client for Claude Models on Google Cloud (Anthropic managed) checks for credentials in the following order. The client uses the first one it finds:

1. A token provider that you pass as `token_provider` (typescript: `bearerTokenProvider`; csharp: `GoogleCloudClientOptions.TokenProvider`; go: `TokenSource`; java: `.bearerTokenSupplier()`; php: `tokenProvider`; rust: `Auth::token_provider()`) when you create the client. It’s a function or token source that returns an access token. The client asks it for a token on every request. Caching and refreshing the token are up to you.
2. A Google credentials object that you pass as `credentials` (typescript: `googleAuth`; csharp: `GoogleCloudClientOptions.GoogleCredential`; java: `.googleCredentials()`; php: `googleCredentials`; ruby: `google_credentials`; rust: `.auth(credentials)`) when you create the client. The Go SDK doesn’t have this option.
3. Application Default Credentials.

Go and Java differ from the other SDKs:

* **Go:** For option 1, the client takes an `oauth2.TokenSource`. It caches the token until the token expires.
* **Java:** Use `GoogleCloudBackend.fromEnv()` to read Application Default Credentials and the environment variables in [Project, location, and workspace resolution](https://platform.claude.com/docs/en/build-with-claude/claude-models-on-google-cloud/anthropic-managed#project-location-and-workspace-resolution).

The client has no environment variable of its own for the credential. Use ADC’s `GOOGLE_APPLICATION_CREDENTIALS` instead.

If your requests go through a proxy that attaches the token for you, set `skip_auth` (typescript, php: `skipAuth`; go: `SkipAuth`; java: `.skipAuth()`; csharp: `GoogleCloudClientOptions.SkipAuth`; rust: `.auth(Auth::None)`). The client then sends no `Authorization` header. You can’t combine this setting with the preceding credential options.

When the `ant` CLI uses Claude Models on Google Cloud (Anthropic managed), it always gets the token from Application Default Credentials. It takes no token provider, credentials object, or setting to skip authentication.

Before you use `ant` with Claude Models on Google Cloud (Anthropic managed), make sure none of these is set:

* An API key

* An authentication token

* A [configuration profile](https://platform.claude.com/docs/en/manage-claude/wif-reference#profile-configuration-file) named by `--profile` or `ANTHROPIC_PROFILE`

* Any of Anthropic’s federation variables:

  * `ANTHROPIC_FEDERATION_RULE_ID`
  * `ANTHROPIC_ORGANIZATION_ID`
  * `ANTHROPIC_SERVICE_ACCOUNT_ID`
  * `ANTHROPIC_IDENTITY_TOKEN`
  * `ANTHROPIC_IDENTITY_TOKEN_FILE`

If one is set, the CLI can use it instead of the Google Cloud settings from [Find your workspace ID](https://platform.claude.com/docs/en/build-with-claude/claude-models-on-google-cloud/anthropic-managed#find-your-workspace-id). The CLI can also stop with an error. For example, it stops if only some of the federation variables are set or the profile doesn’t exist. When more than one credential is set, the CLI prints a note naming the one it uses.

Also leave `ANTHROPIC_WORKSPACE_ID` and the `--workspace-id` flag unset. The CLI still sends that value as an `anthropic-workspace-id` header. Requests to Claude Models on Google Cloud (Anthropic managed) must not carry that header. Set the workspace with `--google-cloud-workspace-id` or `ANTHROPIC_GOOGLE_CLOUD_WORKSPACE_ID` instead.

Like the SDK client, the CLI doesn’t send requests for Claude Models on Google Cloud (Anthropic managed) to `--base-url` or `ANTHROPIC_BASE_URL`.

## Feature support

The following sections list features that are available on Claude Models on Google Cloud (Anthropic managed):

* **[Messages API features](https://platform.claude.com/docs/en/build-with-claude/claude-models-on-google-cloud/anthropic-managed#messages-api-features):** Model capabilities, tools, context management, files, and skills
* **[Claude Managed Agents features](https://platform.claude.com/docs/en/build-with-claude/claude-models-on-google-cloud/anthropic-managed#claude-managed-agents):** Agents, sessions, sandboxes, and scheduled deployments
* **[Claude Code](https://platform.claude.com/docs/en/build-with-claude/claude-models-on-google-cloud/anthropic-managed#claude-code):** Setup and feature availability
* **[Administration and compliance](https://platform.claude.com/docs/en/build-with-claude/claude-models-on-google-cloud/anthropic-managed#administration-and-compliance):** Workspaces, user profiles, reporting and compliance APIs, encryption keys, and data handling options

For features that aren’t supported, see the [Features not supported](https://platform.claude.com/docs/en/build-with-claude/claude-models-on-google-cloud/anthropic-managed#features-not-supported) section. If none of these sections lists a feature that you need, ask your Anthropic account representative whether it’s available.

To check which models support a feature, see the **Availability** section of the feature’s page.

### Messages API features

The [Messages API](https://platform.claude.com/docs/en/api/messages/create), the [Models API](https://platform.claude.com/docs/en/api/models/list), and the following features are available on Claude Models on Google Cloud (Anthropic managed):

* [Advisor tool](https://platform.claude.com/docs/en/agents-and-tools/tool-use/advisor-tool) (Beta)
* [Agent Skills](https://platform.claude.com/docs/en/agents-and-tools/agent-skills/overview)
  * [Custom Skills](https://platform.claude.com/docs/en/build-with-claude/skills-guide#managing-custom-skills)
  * [Pre-built Agent Skills](https://platform.claude.com/docs/en/agents-and-tools/agent-skills/overview#pre-built-agent-skills)
* [Bash tool](https://platform.claude.com/docs/en/agents-and-tools/tool-use/bash-tool)
* [Batch processing](https://platform.claude.com/docs/en/build-with-claude/batch-processing)
* [Browser and computer use SDK toolsets](https://platform.claude.com/docs/en/agents-and-tools/tool-use/browser-use-sdk) (Beta)
* [Browser use tool](https://platform.claude.com/docs/en/agents-and-tools/tool-use/browser-use-tool)
* [Citations](https://platform.claude.com/docs/en/build-with-claude/citations)
* [Classifier refusals](https://platform.claude.com/docs/en/build-with-claude/refusals-and-fallback)
  * [Client-side fallback](https://platform.claude.com/docs/en/build-with-claude/refusals-and-fallback/client-side-fallback) (Beta)
  * [Fallback credit](https://platform.claude.com/docs/en/build-with-claude/fallback-credit) (Beta)
  * [Server-side fallback](https://platform.claude.com/docs/en/build-with-claude/refusals-and-fallback/server-side-fallback) (Beta)
* [Code execution tool](https://platform.claude.com/docs/en/agents-and-tools/tool-use/code-execution-tool)
* [Computer use tool](https://platform.claude.com/docs/en/agents-and-tools/tool-use/computer-use-tool)
* [Context editing](https://platform.claude.com/docs/en/build-with-claude/context-editing) (Beta)
* [Custom tools](https://platform.claude.com/docs/en/agents-and-tools/tool-use/define-tools)
  * [Async tools](https://platform.claude.com/docs/en/agents-and-tools/tool-use/async-tools)
* [Data residency](https://platform.claude.com/docs/en/manage-claude/data-residency)
* [Effort](https://platform.claude.com/docs/en/build-with-claude/effort)
  * [Per-message effort](https://platform.claude.com/docs/en/build-with-claude/effort-per-message) (Beta)
* [Enterprise Frontier Safeguards](https://platform.claude.com/docs/en/manage-claude/enterprise-frontier-safeguards/overview) (Beta)
  * [Enterprise Frontier Safeguards for customer traffic](https://platform.claude.com/docs/en/manage-claude/enterprise-frontier-safeguards/platforms) (Beta)
  * [Safety Cases API](https://platform.claude.com/docs/en/manage-claude/enterprise-frontier-safeguards/safety-cases-api) (Beta)
* [Fast mode](https://platform.claude.com/docs/en/build-with-claude/fast-mode)
* [Files API](https://platform.claude.com/docs/en/build-with-claude/files)
* [Forced tool use](https://platform.claude.com/docs/en/agents-and-tools/tool-use/define-tools#forcing-tool-use)
* [MCP connector](https://platform.claude.com/docs/en/agents-and-tools/mcp-connector) (Beta)
  * [Client-side MCP helpers](https://platform.claude.com/docs/en/agents-and-tools/mcp-connector#client-side-mcp-helpers) (Beta)
* [Memory tool](https://platform.claude.com/docs/en/agents-and-tools/tool-use/memory-tool)
  * [Memory tool helpers](https://platform.claude.com/docs/en/agents-and-tools/tool-use/memory-tool#implement-the-memory-handler) (Beta)
* [Message streaming](https://platform.claude.com/docs/en/build-with-claude/streaming)
  * [Fine-grained tool streaming](https://platform.claude.com/docs/en/agents-and-tools/tool-use/fine-grained-tool-streaming)
* [Message threads](https://platform.claude.com/docs/en/build-with-claude/message-threads) (Beta)
* [Mid-conversation system messages](https://platform.claude.com/docs/en/build-with-claude/mid-conversation-system-messages)
  * [Mid-conversation tool changes](https://platform.claude.com/docs/en/build-with-claude/mid-conversation-system-messages#mid-conversation-tool-changes) (Beta)
  * [Turn-scoped system messages](https://platform.claude.com/docs/en/build-with-claude/mid-conversation-system-messages#turn-scoped-system-messages) (Beta)
* [Multilingual support](https://platform.claude.com/docs/en/build-with-claude/multilingual-support)
* [On-demand compaction](https://platform.claude.com/docs/en/build-with-claude/compaction-on-demand) (Beta)
  * [Tool runner compaction helper](https://platform.claude.com/docs/en/build-with-claude/compaction-on-demand#compact-in-a-loop) (Beta)
* [OpenTelemetry](https://platform.claude.com/docs/en/manage-claude/opentelemetry)
  * [API tracing](https://platform.claude.com/docs/en/manage-claude/opentelemetry/api)
  * [SDK tracing](https://platform.claude.com/docs/en/manage-claude/opentelemetry/sdk)
* [Parallel tool use](https://platform.claude.com/docs/en/agents-and-tools/tool-use/parallel-tool-use)
* [PDF support](https://platform.claude.com/docs/en/build-with-claude/pdf-support)
* [Programmatic tool calling](https://platform.claude.com/docs/en/agents-and-tools/tool-use/programmatic-tool-calling)
* [Prompt caching](https://platform.claude.com/docs/en/build-with-claude/prompt-caching)
  * [1-hour duration](https://platform.claude.com/docs/en/build-with-claude/prompt-caching#1-hour-cache-duration)
  * [5-minute duration (default)](https://platform.claude.com/docs/en/build-with-claude/prompt-caching#how-prompt-caching-works)
  * [Automatic caching](https://platform.claude.com/docs/en/build-with-claude/prompt-caching#automatic-caching)
  * [Cache diagnostics](https://platform.claude.com/docs/en/build-with-claude/cache-diagnostics)
  * [Explicit cache breakpoints](https://platform.claude.com/docs/en/build-with-claude/prompt-caching#explicit-cache-breakpoints)
* [Resumable Messages](https://platform.claude.com/docs/en/build-with-claude/resumption) (Beta)
* [SDK middleware](https://platform.claude.com/docs/en/cli-sdks-libraries/middleware)
* [Search results](https://platform.claude.com/docs/en/build-with-claude/search-results)
* [Streaming refusals](https://platform.claude.com/docs/en/test-and-evaluate/strengthen-guardrails/handle-streaming-refusals)
* [Structured outputs](https://platform.claude.com/docs/en/build-with-claude/structured-outputs)
  * [Strict tool use](https://platform.claude.com/docs/en/agents-and-tools/tool-use/strict-tool-use)
  * [Typed structured output helpers](https://platform.claude.com/docs/en/build-with-claude/structured-outputs#usage)
* [Task budgets](https://platform.claude.com/docs/en/build-with-claude/task-budgets) (Beta)
* [Text editor tool](https://platform.claude.com/docs/en/agents-and-tools/tool-use/text-editor-tool)
* [Thinking](https://platform.claude.com/docs/en/build-with-claude/thinking)
  * [Adaptive thinking](https://platform.claude.com/docs/en/build-with-claude/thinking/adaptive)
  * [Extended thinking](https://platform.claude.com/docs/en/build-with-claude/extended-thinking)
  * [Interleaved thinking](https://platform.claude.com/docs/en/build-with-claude/thinking/interleaved)
  * [Preserved thinking](https://platform.claude.com/docs/en/build-with-claude/preserved-thinking)
  * [Progress updates](https://platform.claude.com/docs/en/build-with-claude/thinking/progress-updates) (Beta)
  * [Thinking titles](https://platform.claude.com/docs/en/build-with-claude/thinking/titles) (Beta)
  * [Turning off thinking](https://platform.claude.com/docs/en/build-with-claude/thinking/turn-off)
* [Threshold compaction](https://platform.claude.com/docs/en/build-with-claude/compaction-threshold) (Beta)
* [Token counting](https://platform.claude.com/docs/en/build-with-claude/token-counting)
* [Tool runner](https://platform.claude.com/docs/en/agents-and-tools/tool-use/tool-runner) (Beta)
* [Tool search tool](https://platform.claude.com/docs/en/agents-and-tools/tool-use/tool-search-tool)
* [Vision (images)](https://platform.claude.com/docs/en/build-with-claude/vision)
* [Web domain restrictions](https://platform.claude.com/docs/en/managed-agents/tools-web-restrictions)
* [Web fetch tool](https://platform.claude.com/docs/en/agents-and-tools/tool-use/web-fetch-tool)
  * [Dynamic filtering](https://platform.claude.com/docs/en/agents-and-tools/tool-use/web-fetch-tool#dynamic-filtering)
* [Web search tool](https://platform.claude.com/docs/en/agents-and-tools/tool-use/web-search-tool)
  * [Dynamic filtering](https://platform.claude.com/docs/en/agents-and-tools/tool-use/web-search-tool#dynamic-filtering)

### Claude Managed Agents

[Claude Managed Agents](https://platform.claude.com/docs/en/managed-agents/overview) is available through Claude Models on Google Cloud (Anthropic managed), including [sessions](https://platform.claude.com/docs/en/managed-agents/sessions) and the following features:

* [Agent configurations](https://platform.claude.com/docs/en/managed-agents/agent-setup) (Beta)
* [Async tools in Claude Managed Agents](https://platform.claude.com/docs/en/managed-agents/async-tools) (Beta)
* [Cloud sandboxes](https://platform.claude.com/docs/en/managed-agents/environments) (Beta)
* [Event deltas](https://platform.claude.com/docs/en/managed-agents/event-deltas) (Beta)
* [GitHub access](https://platform.claude.com/docs/en/managed-agents/github) (Beta)
* [Memory stores](https://platform.claude.com/docs/en/managed-agents/memory) (Beta)
* [Multiagent orchestration](https://platform.claude.com/docs/en/managed-agents/multiagent-orchestration) (Beta)
  * [Dynamic workflows](https://platform.claude.com/docs/en/managed-agents/workflow-runs) (Beta)
  * [Session threads](https://platform.claude.com/docs/en/managed-agents/session-threads) (Beta)
* [Outcomes](https://platform.claude.com/docs/en/managed-agents/define-outcomes) (Beta)
* [Permission policies](https://platform.claude.com/docs/en/managed-agents/permission-policies) (Beta)
* [Scheduled deployments](https://platform.claude.com/docs/en/managed-agents/scheduled-deployments) (Beta)
* [Self-hosted sandboxes](https://platform.claude.com/docs/en/managed-agents/self-hosted-sandboxes) (Beta)
* [Session budgets](https://platform.claude.com/docs/en/managed-agents/budgets) (Beta)
* [Vaults](https://platform.claude.com/docs/en/managed-agents/vaults) (Beta)

Some [Messages API features](https://platform.claude.com/docs/en/build-with-claude/claude-models-on-google-cloud/anthropic-managed#messages-api-features), such as the Files API and the MCP connector, also work with Claude Managed Agents. For details, see the **Availability** section of the feature’s page.

If you plan to use self-hosted sandboxes, read the entries on memory stores and workers in the [Features not supported](https://platform.claude.com/docs/en/build-with-claude/claude-models-on-google-cloud/anthropic-managed#features-not-supported) section.

#### When you revoke access

Access is checked when a session or a deployment is created, not while it runs:

* **Running sessions keep running.** If you revoke Google Cloud access from the identity that created a session, the session doesn’t stop.
* **Scheduled deployments keep running.** A deployment doesn’t re-check its creator’s access on each scheduled run. To stop it, pause, update, or archive it.

To stop a running session, follow these steps:

1. Send the session a [`user.interrupt` event](https://platform.claude.com/docs/en/managed-agents/events-and-streaming#interrupt-the-agent). Don’t send a `user.message` event after it.
2. Wait until the session’s status is `idle`.
3. If you no longer need the session, archive or delete it.

When you remove a user or rotate a service account, review the sessions and deployments that identity created.

### Claude Code

You can use Claude Code with your Google Cloud project. For setup steps and feature availability, see [Claude Code with Claude Models on Google Cloud (Anthropic managed)](https://code.claude.com/docs/en/claude-models-on-google-cloud-anthropic-managed).

### Administration and compliance

The following are also available on Claude Models on Google Cloud (Anthropic managed):

* [Workspaces](https://platform.claude.com/docs/en/build-with-claude/claude-models-on-google-cloud/anthropic-managed#workspaces), in the Claude Console and through the [Admin API](https://platform.claude.com/docs/en/manage-claude/admin-api#cloud-platforms)
* [User profiles for end-customer attribution](https://platform.claude.com/docs/en/manage-claude/user-profiles)
* [Usage and Cost Analytics API](https://platform.claude.com/docs/en/manage-claude/usage-cost-analytics-api) (beta)
* [Usage and Cost API](https://platform.claude.com/docs/en/manage-claude/usage-cost-api) (legacy), usage endpoint only
* [Rate Limits API](https://platform.claude.com/docs/en/manage-claude/rate-limits-api), for reading limits
* [Organization and workspace spend limits](https://platform.claude.com/docs/en/build-with-claude/claude-models-on-google-cloud/anthropic-managed#spend-limits) in the Claude Console
* [Compliance API setting](https://platform.claude.com/docs/en/build-with-claude/claude-models-on-google-cloud/anthropic-managed#compliance-api) in the Claude Console
* [Activity Feed](https://platform.claude.com/docs/en/manage-claude/compliance-activity-feed) through the API (see [Set up the Compliance API](https://platform.claude.com/docs/en/manage-claude/compliance-api-access))
* [Safety Cases API](https://platform.claude.com/docs/en/manage-claude/enterprise-frontier-safeguards/safety-cases-api?cloud=gcp#get-access) (beta)
* [Customer-managed encryption keys](https://platform.claude.com/docs/en/manage-claude/cmek) (CMEK), with Google Cloud KMS keys
* [Zero data retention](https://platform.claude.com/docs/en/build-with-claude/claude-models-on-google-cloud/anthropic-managed#data-retention) (ZDR), on request
* [HIPAA readiness](https://platform.claude.com/docs/en/build-with-claude/claude-models-on-google-cloud/anthropic-managed#hipaa-readiness)

The workspace, usage, cost, and rate limit endpoints, the Activity Feed, and the Safety Cases API use the [base URL without the workspace](https://platform.claude.com/docs/en/build-with-claude/claude-models-on-google-cloud/anthropic-managed#making-requests). Of the three predefined [IAM roles](https://platform.claude.com/docs/en/build-with-claude/claude-models-on-google-cloud/anthropic-managed#iam-roles), only `roles/claude.admin` allows the usage, cost, and Safety Cases API calls.

#### Compliance API

While the [Compliance API](https://platform.claude.com/docs/en/manage-claude/compliance-api) is off, it doesn’t record activity events. You can’t recover those events later. For what else the setting changes, see [Set up the Compliance API](https://platform.claude.com/docs/en/manage-claude/compliance-api-access).

To change the Compliance API setting for the Anthropic organization that setup creates, follow these steps:

1. [Open the Claude Console](https://platform.claude.com/docs/en/build-with-claude/claude-models-on-google-cloud/anthropic-managed#using-the-claude-console).
2. Go to [Compliance in the Claude Console](https://platform.claude.com/data-controls/compliance) (`platform.claude.com/data-controls/compliance`).
3. Use the **Compliance API** toggle.

#### Customer-managed encryption keys

To use your own Google Cloud KMS key with the Anthropic organization that setup creates, follow these steps:

1. Contact your Anthropic account representative to turn on CMEK for the organization. For details, see [Who can use CMEK](https://platform.claude.com/docs/en/manage-claude/cmek#availability).
2. [Open the Claude Console](https://platform.claude.com/docs/en/build-with-claude/claude-models-on-google-cloud/anthropic-managed#using-the-claude-console).
3. Follow [Set up CMEK with Google Cloud KMS](https://platform.claude.com/docs/en/manage-claude/cmek-google-cloud-kms) to create, add, verify, and attach the key. For the steps in the Claude Console, use that page’s **Claude Platform** tab.

#### HIPAA readiness

HIPAA readiness is available on Claude Models on Google Cloud (Anthropic managed). To enable it in the Claude Console, you need the following:

* **Negotiated pricing:** Your organization needs active negotiated pricing with Anthropic. After your pricing takes effect, the **HIPAA compliance** card in the Claude Console can take a day or more to appear.
* **An organization without ZDR:** If your organization has a zero data retention (ZDR) arrangement, set up a separate organization in another Google Cloud project. The separate organization also needs active negotiated pricing with Anthropic.
* **The `roles/claude.admin` role:** [Open the Claude Console](https://platform.claude.com/docs/en/build-with-claude/claude-models-on-google-cloud/anthropic-managed#using-the-claude-console) with this role.

If your organization doesn’t meet these requirements or the **HIPAA compliance** card still doesn’t appear, contact your Anthropic account representative or the [Anthropic sales team](https://claude.com/contact-sales).

HIPAA readiness applies to your whole organization, and it doesn’t carry over from another Anthropic organization. Before you enable it, check the [feature eligibility table](https://platform.claude.com/docs/en/manage-claude/api-and-data-retention#feature-eligibility) and [What HIPAA readiness does not cover](https://platform.claude.com/docs/en/manage-claude/api-and-data-retention#what-hipaa-readiness-does-not-cover). For requirements, covered features, and what to confirm with your Anthropic account representative, see the [HIPAA Implementation Guide](https://trust.anthropic.com/resources).

<Warning>
  After you enable HIPAA readiness for your organization, the configuration is permanent. An administrator can’t disable it.
</Warning>

To accept Anthropic’s Business Associate Agreement (BAA), follow the steps in [Enable in the Console (standard BAA)](https://platform.claude.com/docs/en/manage-claude/api-and-data-retention#enable-in-the-console-standard-baa).

When you accept, Anthropic emails a record of your acceptance to the email address entered during [account setup](https://platform.claude.com/docs/en/build-with-claude/claude-models-on-google-cloud/anthropic-managed#set-up-your-account). Keep the following in mind:

* **A copy for a second address:** Before you accept, you can enter one more address in the same domain as the account setup address. If the account setup address uses a public email provider, you can’t add a second address.
* **Customer-managed encryption keys:** If any workspace has a [customer-managed encryption key](https://platform.claude.com/docs/en/manage-claude/cmek), Anthropic might not email the record. After you accept, download the BAA from the card instead.

### Access to beta features

Some beta features are open only to selected organizations. To use one, the Anthropic organization that setup creates needs its own access.

### Features not supported

The following aren’t supported on Claude Models on Google Cloud (Anthropic managed):

* **API keys, including Admin API keys:** Authenticate with [Google Cloud credentials](https://platform.claude.com/docs/en/build-with-claude/claude-models-on-google-cloud/anthropic-managed#authentication) instead.
* **Signing in with Claude (beta):** To support [signing in with Claude](https://platform.claude.com/docs/en/manage-claude/oauth-apps/sign-in-with-claude), create your app in an organization on the first-party Claude API instead.
* **MCP tunnels:** [MCP tunnels](https://platform.claude.com/docs/en/agents-and-tools/mcp-tunnels/overview) aren’t available on Claude Models on Google Cloud (Anthropic managed).
* **[Memory stores in self-hosted sandboxes](https://platform.claude.com/docs/en/managed-agents/self-hosted-sandboxes-memory):** On Claude Models on Google Cloud (Anthropic managed), memory stores aren’t supported in self-hosted sandboxes. To use them, run the session in a [cloud environment](https://platform.claude.com/docs/en/managed-agents/environments).
* **Pre-built self-hosted sandbox workers:** The [self-hosted workers](https://platform.claude.com/docs/en/managed-agents/self-hosted-sandboxes-workers) in the `ant` CLI and in the Python, TypeScript, and Go SDKs don’t support Claude Models on Google Cloud (Anthropic managed). Instead, implement your own worker that calls the [Environments Work endpoints](https://platform.claude.com/docs/en/api/beta/environments/work) directly. For the roles and permissions your worker needs, see [IAM permissions for environments](https://platform.claude.com/docs/en/api/claude-models-on-google-cloud-anthropic-managed-iam-permissions#environments).
* **Linked billing (beta):** [Linked billing](https://platform.claude.com/docs/en/manage-claude/oauth-apps/linked-billing) isn’t available on Claude Models on Google Cloud (Anthropic managed).
* **Workload authorization grants (beta):** [Workload authorization grants](https://platform.claude.com/docs/en/managed-agents/workload-authorization-grants) aren’t available on Claude Models on Google Cloud (Anthropic managed).

### Context window

Context window sizes on Claude Models on Google Cloud (Anthropic managed) are the same as on the Claude API. For each model’s limit, see [Context windows](https://platform.claude.com/docs/en/build-with-claude/context-windows).

## Billing, rate limits, and logging

### Rate limits

Anthropic manages rate limits for Claude Models on Google Cloud (Anthropic managed). For how rate limits are measured and reported, see [Rate limits](https://platform.claude.com/docs/en/api/rate-limits).

Claude Models on Google Cloud (Anthropic managed) is also subject to [ramp limits](https://platform.claude.com/docs/en/api/rate-limits#ramp-limits), which cap how fast your Anthropic organization’s token usage on a model can grow.

To see your organization’s rate limits, [open the Claude Console](https://platform.claude.com/docs/en/build-with-claude/claude-models-on-google-cloud/anthropic-managed#using-the-claude-console) and go to [Rate limits in the Claude Console](https://platform.claude.com/spending/rate-limits) (`platform.claude.com/spending/rate-limits`). The badge on that page shows **Custom tier** for every organization on Claude Models on Google Cloud (Anthropic managed), whatever its [usage tier](https://platform.claude.com/docs/en/api/rate-limits#about-rate-limits).

To read your limits from code, use the [Rate Limits API](https://platform.claude.com/docs/en/manage-claude/rate-limits-api).

To request higher limits, use the form in the Claude Console:

1. On the **Rate limits** page, click **Request higher limits**.

   <Frame caption="The button is at the top right of the Rate limits page.">
     ![Header of the Rate limits page in the Claude Console, with a Custom tier badge and the Request higher limits button.](https://platform.claude.com/docs/images/rate-limits/request-higher-limits-button.png)
   </Frame>

2. Fill in every field. Rough estimates are fine for the numbers:

   * In **Which models?**, choose the models that need higher limits.
   * Under **Peak tokens per minute**, enter your peak **Input** and **Output** tokens (not daily totals). In **Input**, leave out tokens read from the cache. For most models, they don’t count toward input-token limits (see [Cache-aware ITPM](https://platform.claude.com/docs/en/api/rate-limits#cache-aware-itpm)). The numbers apply to each model you chose. If a model needs different numbers, add them in the next field.
   * In **What are you building, and why do you need higher limits?**, describe your use case and the reason you need higher limits. If you need a higher [monthly spend cap](https://platform.claude.com/docs/en/api/rate-limits#spend-limits), say so here.
   * In **Expected monthly spend**, enter a whole number of US dollars.
   * In **Contact email**, enter one email address for the reply.

   <Frame caption="The form, with an example request.">
     ![Request higher limits form with fields for models, peak tokens per minute, reason, monthly spend, and contact email.](https://platform.claude.com/docs/images/rate-limits/request-higher-limits-form.png)
   </Frame>

3. Click **Send request**.

Anthropic Support reviews your request and replies to the contact email address. Your organization can send one request every 24 hours.

Your organization can’t use the form if it has HIPAA readiness enabled, a zero data retention (ZDR) arrangement, or [customer-managed encryption keys (CMEK) turned on](https://platform.claude.com/docs/en/manage-claude/cmek#availability). The page shows **Contact sales**, or the form shows an error when you send the request. Contact your Anthropic account representative or [contact sales](https://claude.com/contact-sales) instead.

Any other organization can also contact its account representative or sales.

### Billing

Claude Models on Google Cloud (Anthropic managed) bills through Google Cloud Marketplace. Anthropic meters your usage. It reports the usage to Google Cloud in Claude Consumption Units. One Claude Consumption Unit is $0.01 USD. The charges appear on your Google Cloud bill. Anthropic doesn’t send a separate invoice.

View usage and cost data on the **Usage** and **Cost** pages in the [Claude Console](https://platform.claude.com/docs/en/build-with-claude/claude-models-on-google-cloud/anthropic-managed#using-the-claude-console), or query it with the [Usage and Cost Analytics API](https://platform.claude.com/docs/en/manage-claude/usage-cost-analytics-api).

If you have a Google Cloud spend commitment, usage counts toward it the way other Marketplace purchases do.

### Spend limits

The Start, Build, and Scale usage tiers each carry a [monthly spend cap](https://platform.claude.com/docs/en/api/rate-limits#spend-limits). At the cap, API usage pauses until the next month, as [Reaching your spend cap](https://platform.claude.com/docs/en/api/rate-limits#reaching-your-spend-cap) describes. To raise the cap or restore access sooner, [request higher limits](https://platform.claude.com/docs/en/build-with-claude/claude-models-on-google-cloud/anthropic-managed#rate-limits).

To see your tier’s cap or set lower limits, [open the Claude Console](https://platform.claude.com/docs/en/build-with-claude/claude-models-on-google-cloud/anthropic-managed#using-the-claude-console) and go to [Spend limits in the Claude Console](https://platform.claude.com/spending/spend-limits) (`platform.claude.com/spending/spend-limits`). A limit needs at least one recipient for spend limit emails, which the Claude Console asks for if you haven’t added one. The limit to set depends on whose spend you want to restrict:

* **Your organization:** Set **Monthly spend limit**, as [Setting your own spend limit](https://platform.claude.com/docs/en/api/rate-limits#setting-your-own-spend-limit) describes. Until you do, it shows your tier’s cap, or **No limit set** if your tier has none.
* **One workspace:** Set a limit for any workspace except the Default Workspace, as [Setting workspace limits](https://platform.claude.com/docs/en/manage-claude/workspaces#setting-workspace-limits) describes.
* **One team:** Give the team [its own Google Cloud project](https://platform.claude.com/docs/en/build-with-claude/claude-models-on-google-cloud/anthropic-managed#workspaces) and set a limit for that project’s Anthropic organization. A workspace limit alone isn’t enough, because IAM roles granted on the project let the team use every workspace in it.

At a limit you set, requests return the [spend limit error](https://platform.claude.com/docs/en/api/rate-limits#setting-your-own-spend-limit). Spend is counted at list prices, before discounts. Recent usage can take a few hours to count, so requests can keep succeeding for a while after you pass the cap or a limit. You pay for that usage too.

### Data retention

Anthropic is the data processor for Claude Models on Google Cloud (Anthropic managed). Some supporting services, such as Anthropic’s trust and safety systems, process data outside Google Cloud.

Claude Models on Google Cloud (Anthropic managed) follows the same [data retention policy](https://platform.claude.com/docs/en/manage-claude/api-and-data-retention) as the Claude API, including its model-specific requirements.

To request zero data retention (ZDR), contact your Anthropic account representative. A ZDR arrangement on another Anthropic organization doesn’t carry over to your organization for Claude Models on Google Cloud (Anthropic managed).

A ZDR arrangement might not apply to every model. [Covered Models](https://platform.claude.com/docs/en/manage-claude/api-and-data-retention#model-specific-data-retention-requirements), including Claude Opus 5.6, require 30-day data retention unless your organization qualifies to use them under ZDR. Ask your account representative whether you qualify. If you don’t qualify, keep workloads that need ZDR on a model without this requirement, or see the [other ways to use a Covered Model](https://platform.claude.com/docs/en/manage-claude/api-and-data-retention#model-specific-data-retention-requirements).

### Monitoring and logging

[Cloud Audit Logs](https://cloud.google.com/logging/docs/audit) records API activity for Claude Models on Google Cloud (Anthropic managed) in your project. The entries appear under the `claude.googleapis.com` service. They cover only requests that pass through that service. They show when someone opens the Claude Console (in the Admin Activity logs), but they can miss what happens after that. To record changes made in the Claude Console, [turn on the Compliance API](https://platform.claude.com/docs/en/build-with-claude/claude-models-on-google-cloud/anthropic-managed#compliance-api) and read its [Activity Feed](https://platform.claude.com/docs/en/manage-claude/compliance-activity-feed).

Each API route belongs to one of two log types:

* **Data Access logs:** These cover most routes, including messages, batches, files, skills, models, and Claude Managed Agents resources such as credential vaults. These logs are off by default.
* **Admin Activity logs:** These cover the encryption key routes and some other [organization-level routes](https://platform.claude.com/docs/en/build-with-claude/claude-models-on-google-cloud/anthropic-managed#iam-roles) that the IAM permissions page doesn’t list. Admin Activity logs are always on.

To keep a record of requests, [turn on Data Access logs](https://docs.cloud.google.com/logging/docs/audit/configure-data-access) for `claude.googleapis.com` in your project’s audit log settings. Select all the Data Access log types, because different routes use different ones.

For audit log types by route, see [IAM permissions for Claude Models on Google Cloud (Anthropic managed)](https://platform.claude.com/docs/en/api/claude-models-on-google-cloud-anthropic-managed-iam-permissions).

#### Request IDs

Successful responses from Claude Models on Google Cloud (Anthropic managed) carry the [`request-id`](https://platform.claude.com/docs/en/api/errors#request-id) header.

## Moving from an existing Anthropic organization

You can’t convert an existing Anthropic organization into an organization for Claude Models on Google Cloud (Anthropic managed). That includes an organization you use with the Claude API directly.

Plan the move as a cutover to a new organization:

* **Create the new organization first.** Follow [Set up your account](https://platform.claude.com/docs/en/build-with-claude/claude-models-on-google-cloud/anthropic-managed#set-up-your-account).
* **Recreate access and configuration.** API keys, workspaces, and Claude Console settings don’t carry over. Grant [IAM roles](https://platform.claude.com/docs/en/build-with-claude/claude-models-on-google-cloud/anthropic-managed#iam-roles) on the project instead of creating API keys. To recreate your workspaces, see [Workspaces](https://platform.claude.com/docs/en/build-with-claude/claude-models-on-google-cloud/anthropic-managed#workspaces). For ZDR arrangements, see [Data retention](https://platform.claude.com/docs/en/build-with-claude/claude-models-on-google-cloud/anthropic-managed#data-retention).
* **Plan for stored resources.** Files, skills, batches, and Claude Managed Agents resources stay in the existing organization.
* **Update your integration.** For what changes and what stays the same, see [Making requests](https://platform.claude.com/docs/en/build-with-claude/claude-models-on-google-cloud/anthropic-managed#making-requests). To check the features that your code uses, see the [Feature support](https://platform.claude.com/docs/en/build-with-claude/claude-models-on-google-cloud/anthropic-managed#feature-support) section.
* **Cut over on your own schedule.** The two organizations are independent and can serve traffic in parallel. You can move workloads gradually. The existing organization keeps its current billing. Before you shift production traffic, check the [rate limits for Claude Models on Google Cloud (Anthropic managed)](https://platform.claude.com/docs/en/build-with-claude/claude-models-on-google-cloud/anthropic-managed#rate-limits).

## Migrating from Claude Models on Google Cloud (Google managed)

To move to Claude Models on Google Cloud (Anthropic managed), complete the following steps. Before you move workloads that rely on a ZDR arrangement, see [Data retention](https://platform.claude.com/docs/en/build-with-claude/claude-models-on-google-cloud/anthropic-managed#data-retention). For what changes when you move, see [How the two Google Cloud offerings differ](https://platform.claude.com/docs/en/build-with-claude/claude-models-on-google-cloud/overview#how-the-two-google-cloud-offerings-differ).

<Steps>
  <Step title="Set up your account">
    Complete every step in [Set up your account](https://platform.claude.com/docs/en/build-with-claude/claude-models-on-google-cloud/anthropic-managed#set-up-your-account).
  </Step>

  <Step title="Set up access">
    Grant `roles/claude.user` to each identity that calls Claude Models on Google Cloud (Anthropic managed). Set your project and workspace ID as environment variables. For both, see [Before making API calls](https://platform.claude.com/docs/en/build-with-claude/claude-models-on-google-cloud/anthropic-managed#before-making-api-calls).
  </Step>

  <Step title="Install the SDK package">
    Install the package that provides the client for Claude Models on Google Cloud (Anthropic managed). See [Install an SDK](https://platform.claude.com/docs/en/build-with-claude/claude-models-on-google-cloud/anthropic-managed#install-an-sdk).
  </Step>

  <Step title="Replace the import and the client">
    Change the code that imports and creates your client. Use `AnthropicGoogleCloud` (csharp: `AnthropicGoogleCloudClient`; go: `googlecloud.NewClient()`; java: `GoogleCloudBackend`; php: `Anthropic\GoogleCloud\Client`; ruby: `Anthropic::GoogleCloudClient`; rust: `google_cloud::Client`) in place of `AnthropicVertex` (csharp: `AnthropicVertexClient`; go: `vertex.WithGoogleAuth()`; java: `VertexBackend`; php: `Anthropic\Vertex\Client`; ruby: `Anthropic::VertexClient`; rust: `vertex::ClientBuilder`). In a cURL request, change the URL, the headers, and the body. Your current code creates a client for Claude Models on Google Cloud (Google managed). For example, the following code creates that client with the global endpoint:

    <CodeGroup exclude="shell:CLI">
      ```bash cURL
      curl https://aiplatform.googleapis.com/v1/projects/MY_PROJECT_ID/locations/global/publishers/anthropic/models/claude-opus-5-6:rawPredict \
        -H "Authorization: Bearer $(gcloud auth print-access-token)" \
        -H "Content-Type: application/json" \
        -d '{
          "anthropic_version": "2026-10-21",
          "messages": [{"role": "user", "content": "Hey Claude!"}],
          "max_tokens": 1024
        }'
      ```

      <CodeGroupItem language="CLI">
        The `ant` CLI doesn’t support Claude Models on Google Cloud (Google managed).
      </CodeGroupItem>

      ```python Python
      from anthropic import AnthropicVertex

      project_id = "MY_PROJECT_ID"
      region = "global"

      client = AnthropicVertex(project_id=project_id, region=region)
      ```

      ```typescript TypeScript
      import { AnthropicVertex } from "@anthropic-ai/vertex-sdk";

      const projectId = "MY_PROJECT_ID";
      const region = "global";

      const client = new AnthropicVertex({
        projectId,
        region
      });
      ```

      ```csharp C#
      using Anthropic.Vertex;

      var projectId = "MY_PROJECT_ID";
      var region = "global";

      var client = new AnthropicVertexClient(new AnthropicVertexCredentials(region, projectId));
      ```

      ```go Go
      import (
      	"context"

      	"github.com/anthropics/anthropic-sdk-go/v2"
      	"github.com/anthropics/anthropic-sdk-go/v2/vertex"
      )
      // ...
      	// Uses default Google Cloud credentials
      	client := anthropic.NewClient(
      		vertex.WithGoogleAuth(context.Background(), "global", "MY_PROJECT_ID"),
      	)
      ```

      ```java Java
      import com.anthropic.client.AnthropicClient;
      import com.anthropic.client.okhttp.AnthropicOkHttpClient;
      import com.anthropic.vertex.backends.VertexBackend;
      import com.google.auth.oauth2.GoogleCredentials;

      void main() throws Exception {
          AnthropicClient client = AnthropicOkHttpClient.builder()
              .backend(
                  VertexBackend.builder()
                      .googleCredentials(GoogleCredentials.getApplicationDefault())
                      .region("global")
                      .project("MY_PROJECT_ID")
                      .build()
              )
              .build();
      }
      ```

      ```php PHP
      use Anthropic\Vertex;

      $client = Vertex\Client::fromEnvironment(
          region: 'global',
          projectId: 'MY_PROJECT_ID',
      );
      ```

      ```ruby Ruby
      require "anthropic"

      client = Anthropic::VertexClient.new(
        region: "global",
        project_id: "MY_PROJECT_ID"
      )
      ```

      ```rust Rust
      use anthropic::platforms::vertex;

      let client = vertex::ClientBuilder::from_env()
          .region("global")
          .project("MY_PROJECT_ID")
          .build()?;
      ```
    </CodeGroup>

    The following code creates the client for Claude Models on Google Cloud (Anthropic managed):

    <CodeGroup>
      ```bash cURL
      curl "https://claude.googleapis.com/v1/projects/$ANTHROPIC_GOOGLE_CLOUD_PROJECT/locations/global/workspaces/$ANTHROPIC_GOOGLE_CLOUD_WORKSPACE_ID/invoke/v1/messages" \
        -H "Authorization: Bearer $(gcloud auth application-default print-access-token)" \
        -H "content-type: application/json" \
        -H "anthropic-version: 2026-10-21" \
        -d '{
          "model": "claude-opus-5-6",
          "max_tokens": 1024,
          "messages": [
            {"role": "user", "content": "Hello, Claude"}
          ]
        }'
      ```

      ```bash CLI
      ant messages create \
        --model claude-opus-5-6 \
        --max-tokens 1024 \
        --message '{role: user, content: "Hello, Claude"}'
      ```

      ```python Python
      from anthropic import AnthropicGoogleCloud

      client = AnthropicGoogleCloud()
      ```

      ```typescript TypeScript
      import { AnthropicGoogleCloud } from "@anthropic-ai/google-cloud-sdk";

      const client = new AnthropicGoogleCloud();
      ```

      ```csharp C#
      using Anthropic.GoogleCloud;

      var client = new AnthropicGoogleCloudClient();
      ```

      ```go Go
      import (
      	"context"

      	"github.com/anthropics/anthropic-sdk-go/v2"
      	"github.com/anthropics/anthropic-sdk-go/v2/googlecloud"
      )
      // ...
      	client, err := googlecloud.NewClient(context.Background(), googlecloud.ClientConfig{})
      	if err != nil {
      		panic(err)
      	}
      ```

      ```java Java
      import com.anthropic.client.AnthropicClient;
      import com.anthropic.client.okhttp.AnthropicOkHttpClient;
      import com.anthropic.googlecloud.backends.GoogleCloudBackend;

      void main() {
          AnthropicClient client = AnthropicOkHttpClient.builder()
              .backend(GoogleCloudBackend.fromEnv())
              .build();
      }
      ```

      ```php PHP
      use Anthropic\GoogleCloud\Client;

      $client = new Client();
      ```

      ```ruby Ruby
      require "anthropic"

      client = Anthropic::GoogleCloudClient.new
      ```

      ```rust Rust
      use anthropic::platforms::google_cloud;

      let client = google_cloud::Client::from_env()?;
      ```
    </CodeGroup>

    The new client reads your project and workspace ID from the environment variables you set in [Find your workspace ID](https://platform.claude.com/docs/en/build-with-claude/claude-models-on-google-cloud/anthropic-managed#find-your-workspace-id). You don’t pass them when you create the client. Your Messages API calls stay as they are, except for the model IDs and features in the next step.
  </Step>

  <Step title="Check model IDs and features">
    * **Model IDs:** If you use a model earlier than Claude 4.6, replace the `@` before the snapshot date in its ID with a hyphen. For example, `claude-haiku-4-5@20251001` becomes `claude-haiku-4-5-20251001`. For the models and their IDs, see [API model IDs](https://platform.claude.com/docs/en/build-with-claude/claude-models-on-google-cloud/anthropic-managed#api-model-ids).
    * **Features:** Check [Feature support](https://platform.claude.com/docs/en/build-with-claude/claude-models-on-google-cloud/anthropic-managed#feature-support) for each feature your code uses.
    * **Location:** If you use a multi-region or regional endpoint today, check which location Claude Models on Google Cloud (Anthropic managed) uses. See [Project, location, and workspace resolution](https://platform.claude.com/docs/en/build-with-claude/claude-models-on-google-cloud/anthropic-managed#project-location-and-workspace-resolution).
  </Step>

  <Step title="Run a test request">
    Run the request in [Making requests](https://platform.claude.com/docs/en/build-with-claude/claude-models-on-google-cloud/anthropic-managed#making-requests) to check that your setup works. Then run your own code. If a call fails with a permission error, see [Troubleshooting account setup](https://platform.claude.com/docs/en/build-with-claude/claude-models-on-google-cloud/anthropic-managed#troubleshooting-account-setup). Before you move production traffic, check the [rate limits for Claude Models on Google Cloud (Anthropic managed)](https://platform.claude.com/docs/en/build-with-claude/claude-models-on-google-cloud/anthropic-managed#rate-limits).
  </Step>
</Steps>

## Support

[Google Cloud Support](https://cloud.google.com/support) handles your Google Cloud account, access, and billing. [Anthropic Support](https://support.claude.com/en/articles/9015913-how-to-get-support) handles Claude itself, including models, API errors, and rate limits. To request higher limits, see the [rate limits for Claude Models on Google Cloud (Anthropic managed)](https://platform.claude.com/docs/en/build-with-claude/claude-models-on-google-cloud/anthropic-managed#rate-limits).

## Next steps

<CardGroup cols={2}>
  <Card title="Features overview" icon="stack" href="https://platform.claude.com/docs/en/build-with-claude/overview">
    Explore Claude’s features.
  </Card>

  <Card title="IAM permissions" icon="lock" href="https://platform.claude.com/docs/en/api/claude-models-on-google-cloud-anthropic-managed-iam-permissions">
    Look up permissions, roles, and audit log types.
  </Card>

  <Card title="Model deprecations" icon="arrow-clockwise" href="https://platform.claude.com/docs/en/about-claude/model-deprecations">
    As safer and more capable models launch, Anthropic regularly retires older ones. See all API deprecations, along with recommended replacements.
  </Card>

  <Card title="Google Cloud Marketplace" icon="coins" href="https://console.cloud.google.com/marketplace">
    Manage your subscription and billing.
  </Card>
</CardGroup>